---
title: Claude Fable 5
url: https://platform.claude.com/docs/en/models/fable-5/overview
description: "Claude Fable 5 reference: lifecycle status, model IDs on every platform, context window, output limits, pricing, and migration resources. Claude Fable 5 is a legacy model, and Claude Fable 5.2 is the current Fable model."
---

**Legacy.** Released June 9, 2026.

Although Claude Fable 5 is still available, you should consider migrating to Claude Fable 5.2. [See Claude Fable 5.2](https://platform.claude.com/docs/en/models/fable-5-2/overview) · [Migrate to Claude Fable 5.2](https://platform.claude.com/docs/en/models/fable-5-2/migration-guide#migrating-from-claude-fable-5-to-claude-fable-5-2)

Model ID: `claude-fable-5`

Context window: 1M tokens · Max output: 128K tokens · Input pricing: $10 / MTok · Output pricing: $50 / MTok

[Announcement](https://www.anthropic.com/news/claude-fable-5-mythos-5)

## Fable versus Mythos

[Claude Mythos 5](https://platform.claude.com/docs/en/models/mythos-5/overview) is offered separately for defensive cybersecurity workflows and is available only to organizations verified through Anthropic’s verification programs, such as the [Cyber Verification Program](https://support.claude.com/en/articles/14604842). It shares Claude Fable 5’s specifications and pricing.

## How it compares to the current lineup

| Model | Context | Max output | Price / MTok | Thinking | Default effort | Knowledge cutoff |
| :---- | :---- | :---- | :---- | :---- | :---- | :---- |
| [Claude Fable 5.2](https://platform.claude.com/docs/en/models/fable-5-2/overview) | 1M | 128K | $8 / $40 | Adaptive (always on) | `high` | Jun 2026 |
| **Claude Fable 5** (this model) | 1M | 128K | $10 / $50 | Adaptive (always on) | `high` | Jan 2026 |
| [Claude Opus 5.6](https://platform.claude.com/docs/en/models/opus-5-6/overview) | 1M | 128K | $4 / $20 | Adaptive (always on) | `medium` | Oct 2026 |
| [Claude Sonnet 5.6](https://platform.claude.com/docs/en/models/sonnet-5-6/overview) | 1M | 128K | $2 / $10 | Adaptive (always on) | `medium` | Oct 2026 |
| [Claude Haiku 5.5](https://platform.claude.com/docs/en/models/haiku-5-5/overview) | 1M | 128K | From $0.10 / $0.50 | Adaptive | `medium` | Jun 2026 |

* **Context:** 1M tokens is roughly 555k words or 2.5M Unicode characters on the current tokenizer (introduced with Claude Opus 4.7); models before it fit about 750k words in 1M tokens. 200k tokens is roughly 150k words.
* **Max output:** Synchronous Messages API limit. On the Message Batches API, Claude Opus 5.5, Claude Opus 5, Claude Sonnet 5.5, Claude Sonnet 5, Claude Haiku 5.5, Claude Opus 4.8, Claude Opus 4.7, Claude Opus 4.6, and Claude Sonnet 4.6 support up to 300k output tokens with the output-300k-2026-03-24 beta header.
* **Price / MTok:** Input / output, base price per million tokens. Batch API requests are 50% off; prompt caching reads cost 10% of the base input price (2.5% on Claude Fable 5.2, Claude Mythos 5.2, Claude Fable 5.1, and Claude Mythos 5.1, 5% on Claude Opus 5.6, Claude Opus 5.5, Claude Sonnet 5.6, and Claude Sonnet 5.5). See Pricing for the full list.
* **Thinking:** Adaptive thinking lets the model decide how much to think, steered by effort. Extended thinking is the manual budget\_tokens mode on earlier models.
* **Default effort:** The effort parameter’s default on the Claude API. Models without a value don’t support the parameter.
* **Knowledge cutoff:** Reliable knowledge cutoff: the date through which the model’s knowledge is most extensive and reliable.

## Specifications

### Model IDs

| Platform | Model ID |
| :---- | :---- |
| Claude API | `claude-fable-5` |
| [Amazon Bedrock](https://platform.claude.com/docs/en/build-with-claude/claude-in-amazon-bedrock) | `anthropic.claude-fable-5` |
| [Amazon Bedrock (bedrock-runtime)](https://platform.claude.com/docs/en/build-with-claude/claude-on-amazon-bedrock-legacy) | `global.anthropic.claude-fable-5` |
| [Claude Models on Google Cloud (Google managed)](https://platform.claude.com/docs/en/build-with-claude/claude-models-on-google-cloud/google-managed) | `claude-fable-5` |
| [Microsoft Foundry](https://platform.claude.com/docs/en/build-with-claude/claude-in-microsoft-foundry) | `claude-fable-5` |
| [Claude Platform on AWS](https://platform.claude.com/docs/en/build-with-claude/claude-platform-on-aws) | `claude-fable-5` |
| [Claude Models on Google Cloud (Anthropic managed)](https://platform.claude.com/docs/en/build-with-claude/claude-models-on-google-cloud/anthropic-managed) | `claude-fable-5` |

### Pricing

| Feature | Value |
| :---- | :---- |
| Input | $10 / MTok |
| Output | $50 / MTok |
| [5m cache write](https://platform.claude.com/docs/en/build-with-claude/prompt-caching) | $12.50 / MTok |
| [1h cache write](https://platform.claude.com/docs/en/build-with-claude/prompt-caching) | $20 / MTok |
| [Cache read](https://platform.claude.com/docs/en/build-with-claude/prompt-caching) | $1 / MTok |
| [Batch API](https://platform.claude.com/docs/en/build-with-claude/batch-processing) | 50% discount on input and output |

[Full price list](https://platform.claude.com/docs/en/about-claude/pricing)

### Capabilities

| Feature | Value |
| :---- | :---- |
| [Context window](https://platform.claude.com/docs/en/build-with-claude/context-windows) | 1M tokens |
| Max output | 128K tokens |
| [Thinking](https://platform.claude.com/docs/en/build-with-claude/thinking) | Adaptive (always on) |
| [Default effort](https://platform.claude.com/docs/en/build-with-claude/effort) | `high` |
| Input → output | Text and images → text |
| Reliable knowledge cutoff | Jan 2026 |
| Training data cutoff | Jan 2026 |

### Availability

| Feature | Value |
| :---- | :---- |
| [Status](https://platform.claude.com/docs/en/about-claude/model-deprecations) | Active (legacy) |
| Released | June 9, 2026 |
| Retirement | Not sooner than June 9, 2027 |
| Platforms | Claude API, [Amazon Bedrock](https://platform.claude.com/docs/en/build-with-claude/claude-in-amazon-bedrock), [Amazon Bedrock (bedrock-runtime)](https://platform.claude.com/docs/en/build-with-claude/claude-on-amazon-bedrock-legacy), [Claude Models on Google Cloud (Google managed)](https://platform.claude.com/docs/en/build-with-claude/claude-models-on-google-cloud/google-managed), [Microsoft Foundry](https://platform.claude.com/docs/en/build-with-claude/claude-in-microsoft-foundry), [Claude Platform on AWS](https://platform.claude.com/docs/en/build-with-claude/claude-platform-on-aws), [Claude Models on Google Cloud (Anthropic managed)](https://platform.claude.com/docs/en/build-with-claude/claude-models-on-google-cloud/anthropic-managed) |

## Resources

<CardGroup cols={3}>
  <Card title="Migrate to Claude Fable 5.2" icon="arrows-left-right" href="https://platform.claude.com/docs/en/models/fable-5-2/migration-guide#migrating-from-claude-fable-5-to-claude-fable-5-2">
    What changes when moving from Claude Fable 5 to Claude Fable 5.2.
  </Card>

  <Card title="Claude Fable 5.2" icon="arrow-right" href="https://platform.claude.com/docs/en/models/fable-5-2/overview">
    The current Fable model: overview, specs, and resources.
  </Card>

  <Card title="Prompting Claude Fable 5" icon="lightbulb" href="https://platform.claude.com/docs/en/build-with-claude/prompt-engineering/prompting-claude-fable-5">
    Model-specific prompting guidance for long-horizon and agentic work.
  </Card>

  <Card title="Refusals and fallback" icon="shield" href="https://platform.claude.com/docs/en/build-with-claude/refusals-and-fallback">
    Handle classifier refusals and retry on another Claude model with the `fallbacks` parameter.
  </Card>
</CardGroup>

## Reference

<CardGroup cols={3}>
  <Card title="System prompt" icon="text" href="https://platform.claude.com/docs/en/release-notes/system-prompts/overview#claude-fable-5">
    The system prompt Claude Fable 5 uses on claude.ai and the Claude apps.
  </Card>

  <Card title="System card" icon="file" href="https://www.anthropic.com/claude-fable-5-mythos-5-system-card">
    Safety evaluations and deployment decisions for Claude Fable 5 and Claude Mythos 5.
  </Card>

  <Card title="Pricing" icon="coins" href="https://platform.claude.com/docs/en/about-claude/pricing">
    Full price list, including batch discounts and prompt caching rates.
  </Card>

  <Card title="Model IDs and versioning" icon="fingerprint" href="https://platform.claude.com/docs/en/about-claude/models/model-ids-and-versions">
    How model IDs, aliases, and pinned snapshots work.
  </Card>

  <Card title="Model deprecations" icon="clock" href="https://platform.claude.com/docs/en/about-claude/model-deprecations">
    Lifecycle status and retirement commitments for every Claude model.
  </Card>
</CardGroup>